Frequently asked questions
Answers to common questions about Claude Academy: signing in, moving from Skilljar, badges and certificates, courses, and your data.
Sign-in and access
Why can’t I sign in?
Academy signs you in with your Claude account: click “Sign in”, authorize at claude.ai, and you’re back. Two common issues: (1) if you don’t have a Claude account yet, create one first at claude.ai; (2) if you have multiple Claude accounts or organizations, Academy connects to the one you’re signed in to at claude.ai when you authorize. Sign out of claude.ai, sign back in with the account you want, and try again.
Why is Academy a separate site from Claude? Why do I have to sign in again?
Academy lives at its own address, so signing in is a quick one-time authorization: we send you to claude.ai, you approve, and you’re back. Your Academy identity is your Claude account; there’s nothing separate to manage.
I signed in with my company’s SSO, but Academy shows my personal account
Academy links your learning to the Claude account, and the organization inside it, that was active when you authorized. If that was a personal account, your enrollments were recorded there. To get company-attributed learning going forward: sign out of claude.ai, sign back in through your company’s SSO, then re-authorize Academy. Enrollments and progress on the personal account stay there. If that personal account uses the same email address as your company sign-in, you can move those courses to your organization once you’re signed in with your organization, from Your learning or the course’s page. Courses can’t be moved between Claude accounts with different email addresses.
What is Claude Academy? Is it free? Do I need a paid plan or a work account?
Claude Academy is Anthropic’s home for learning, with structured courses and tutorials on AI and Claude. It’s free: you can browse the catalog without signing in at all, and signing in with a free Claude account is what saves your progress and lets you earn completion badges. You don’t need a paid plan, and you don’t need a work account. A personal Claude account works.
Academy says I haven’t been added to my organization yet
That message means your Claude account isn’t attached to your organization’s Academy access yet. It isn’t something you can fix from Academy. Ask your organization’s Claude admin to add you. Once they have, sign out of claude.ai, sign back in, and re-authorize Academy.
Migrating from Skilljar
What’s happening to anthropic.skilljar.com, and when?
Our old course site, anthropic.skilljar.com, closes in early December. After that you won’t be able to sign in, see your history, or download certificates there. Before then, import your history into Claude Academy and save any certificate PDFs you want.
How do I bring my Skilljar progress over to Claude Academy?
Sign in here with a Claude account that uses the same email you used on anthropic.skilljar.com (you can create a free one). Then use the “Import your Skilljar progress” banner on Your learning, or the same option in Settings.
What carries over from Skilljar, and what doesn’t?
Nearly all your courses and all your certificates carry over, and certificates appear here as completion badges with their original dates. Your place inside an unfinished course doesn’t carry over. Start it again here, or finish it on the old site at least two days before it closes, and it will show as completed here, even if you’ve already imported.
I used anthropic.skilljar.com, but I don’t see the import banner
The banner appears only when there’s course activity under your Claude account’s email. Activity on the old site can take up to two days to show up. If your emails match and it’s still missing from Your learning and Settings after that, use the support messenger in the corner of the page. If you’ve already imported, the banner doesn’t come back, and your courses are on Your learning.
My Skilljar email is different from my Claude account email. Can you move my history across?
No. The import only works when the two emails match, and we can’t merge history across emails. You can create a free Claude account with your Skilljar email and import there, or pass the course quizzes here to earn the badges again.
I’m leaving my company. Can you transfer my learning to a new email address?
Academy learning is attached to your Claude account rather than an email address, so there’s no transfer option today. If your history is on your personal Claude account, it stays with you when you change jobs. If it’s on a company-managed account you’re losing access to, we can’t move it, because account merging across different emails isn’t supported. We know that’s painful. Completion badges you’ve shared can still be verified at their public links.
My company’s email domain was allowlisted for partner access on Skilljar. Is that automatically enabled on the new platform?
No. If your company is in Anthropic’s partner program, keep using the partner training site, anthropic-partners.skilljar.com. The anthropic.skilljar.com closure doesn’t affect it.
I have two accounts, one on anthropic.skilljar.com and one on anthropic-partners.skilljar.com. Which one migrated? Can you merge them?
Neither moves over on its own, and we can’t merge them. Import your anthropic.skilljar.com history into a Claude account with the same email as that account before the site closes in early December. The closure doesn’t affect your anthropic-partners.skilljar.com account.
I earned certificates on Skilljar. Where do I find them?
Once you import, each one appears on Your learning as a completion badge with its original date, and you can download or share it. You won’t be able to download certificates from the old site after it closes in early December, so save any PDFs you want before then.
Completion badges
Can I change my name on my completion badge?
Yes. Open the badge on Your learning and choose “Edit name”. Badges are issued automatically with your Claude account name when you pass the final required quiz. If we couldn’t fill it in, you’ll type it when you claim the badge. You can change the name any time, and a rename keeps the badge’s public verification link the same, so anywhere you’ve already shared it keeps working.
I finished every lesson. Where’s my completion badge?
Completion badges are earned by passing the course’s quizzes (every lesson quiz, plus the final assessment where the course has one), rather than by finishing the lessons. Check the course page for any quiz you haven’t passed yet; once the last one is passed, your completion badge is issued immediately. Retakes are unlimited, so you can try again right away, unless you’ve reached the daily limit on completion badges. In that case the quiz opens again at midnight US Pacific time.
Can I delete a completion badge?
You can’t delete a completion badge yourself yet. Message support through the support messenger in the corner of the page, and they’ll delete it for you. Deletion is permanent, and the badge’s shared link stops working. Your course progress stays, so you can claim a new badge later, with a new link.
The course ended with a feedback form and I closed the tab without submitting. Did I lose my completion badge?
No. Your completion badge isn’t tied to the feedback form. Completion badges are issued the moment you pass the final required quiz, before any feedback step. Check Your learning: it should already be there. If it isn’t (this can happen when we couldn’t pre-fill your name), open the course and claim it. Your quiz passes are stored, so nothing is lost.
I didn’t pass the final quiz. Do I retake the whole course or just the quiz? Is there a retry limit or timeout?
Just the quiz. Your lesson progress and any quizzes you’ve already passed stay passed, so you only retake the one you missed. There’s no retry limit; you can retake it immediately, unless you’ve reached the daily limit on completion badges. In that case it opens again at midnight US Pacific time.
Does my completion badge expire? Do I need to re-certify when new Claude versions come out?
Completion badges don’t expire. They record that you completed the course as it existed when you took it, with the issue date shown on the verification page. There’s no required re-certification when new Claude versions ship; if a course is substantially updated, you’re welcome to retake it.
This course updated while I was taking it. What does that mean for my completion badge?
Your work isn’t lost. When we update a course, quizzes you’ve already passed stay passed, and a completion badge you’ve already earned stays valid. A course update never takes one back. If you’re mid-course when an update lands, you may occasionally see new or changed lessons or quizzes to finish before your completion badge is issued, but you never start over. And you don’t need to redo a course you’ve already completed unless we announce otherwise.
How do I download or share my completion badge?
Every completion badge you’ve earned is listed on Your learning, at academy.claude.com. Open a badge there and choose Download PDF to save a copy, or Add to LinkedIn to put it on your profile. Each badge also has a public verification link you can share anywhere. Anyone with the link can confirm it’s genuine. There’s nothing to request from support: if you’ve earned it, it’s already on Your learning.
I’m registered for a Claude certification exam. Is that the same as an Academy completion badge?
No. They’re two different things. Academy completion badges are free and are earned by passing a course’s quizzes on academy.claude.com. The Claude certification exams are a separate paid, proctored program: the exams are delivered by Pearson and the credential is issued through Credly, not by Academy. If your question is about scheduling an exam, exam access, a voucher, or a credential you earned by exam, that’s the Pearson/Credly program that’s only available to companies in Anthropic’s partner program through the partner training site(opens in new tab). If you’re asking how to download or share a completion badge you earned on academy.claude.com, see “How do I download or share my completion badge?” above. You don’t need to contact support.
Courses and progress
How do I withdraw from a course?
On the course page, choose Withdraw from course. The course leaves your enrolled list, and your progress stays, so if you enroll again later you pick up where you left off.
How many times can I retake a quiz?
As many times as you like. There’s no retake limit. If you’ve reached the daily limit on completion badges, quizzes in courses where you don’t have the badge yet stay closed until midnight US Pacific time. Each attempt is graded fresh, and a previous failed attempt never counts against you.
The course is listed as 4 hours but it took me less. Do I still get the completion badge?
Yes. Listed durations are estimates to help you plan. Completion is based on working through the lessons and passing the quizzes, not on time spent, so fast is fine.
Can I change a video’s speed, or read it instead?
You can change the speed in the video player: open the gear menu and choose a playback speed. Some lesson videos also have a transcript, which you’ll find under the player.
Are the videos available in my language?
Most videos in Claude 101 and AI Fluency: Framework and foundations are dubbed in German, French, Japanese, and Korean. Almost everywhere else, including on Spanish and Chinese pages, the video plays in English. Its transcript, when there is one, is usually translated.
A code sample in a lesson doesn’t run (it uses a deprecated flag). Is this course out of date?
Thanks for catching that. Send the course, lesson, and code sample through the support messenger in the corner of the page, and it goes to the content team. You don’t need to wait for a fix to finish the course.
Personal courses and your organization
Why does a course say “Personal”?
If you took a course while signed in with a personal Claude account, and you’re also a member of a Team or Enterprise organization, that course is marked “Personal”. Personal courses don’t count toward your organization.
Can I move a course to my organization?
Yes. On Your learning, a banner shows how many of your courses count elsewhere and offers to move them. Nothing moves until you confirm. The confirmation lists each course, and you choose which ones to move.
What does my organization see after a move?
People who can view your organization’s reports will see the courses you moved, with your progress and dates. Quiz scores are never shared.
Emails and notifications
I’m getting too many emails from Academy. How do I turn them off?
Academy currently sends only one email: a completion notification when you earn a badge. It’s a transactional record of your credential, so there’s no unsubscribe.
Privacy and data
Will my employer see my progress?
Your employer sees your Academy data only if you enrolled in a course or imported your Skilljar history while signed in with your company’s Claude organization, or later moved a course into it. If you did, your organization’s owners and admins, and members whose role includes the Analytics permission, can see those courses, your email address or Claude account ID, your status, and the dates you enrolled, finished, and earned a badge. They never see quiz scores, attempts, or time spent. Courses that count toward your personal account aren’t visible to any organization.
How do I delete my account? Does this delete my data in Skilljar also?
You can delete your Academy data without deleting your Claude account. Click your avatar in the top right, choose Settings, then choose Delete your Academy data. This permanently removes your enrollments, progress, activity, quiz attempts, and completion badges, and shared badge links stop working. Deleting your Claude account also deletes your Academy data, so save any badges you want to keep first. Deleting your Academy data doesn’t change anything on Skilljar.
What happens to what I type in search?
Academy’s search can match pages to the meaning of your search, not only its keywords. When it does, a line under the search box says “Search finds the most relevant pages for what you’re looking for.” Your search text is then sent as you type to Google Cloud, one of Anthropic’s service providers, and the result is used to rank pages. Anthropic doesn’t log your search text or save it to a database. The search service holds recent searches in memory to answer repeats faster. If you don’t see that line while you search, your search text isn’t sent to the search service or to Google Cloud, and search matches keywords only (for example, when you’re signed in, and semantic search isn’t available for your organization). Search also falls back to keywords when the service is unavailable.
Where the search_academy MCP tool ranks by meaning, searches an AI client makes with it go to Google Cloud, regardless of your organization, as the MCP server is unauthenticated. When you ask Claude a question from either the search box or the Ask Claude button in the corner of the page, your question is matched to pages the same way, if semantic search is available for your organization. Anthropic’s service providers are listed at trust.anthropic.com/subprocessors(opens in new tab).
The “Claude in Academy” setting, for organization admins
What does the “Claude in Academy” setting control?
This setting decides whether members of your organization can use the Claude-powered features in Claude Academy (academy.claude.com): asking Claude questions about what they’re learning, and the lesson tools that turn a passage into a diagram or quiz them on it. When it’s off, members don’t see those features. They can still sign in, take courses, and earn badges. For Team and Enterprise plans, the organization’s Primary owner or an Owner can change the setting at any time in Admin settings > Claude Academy.
Does “Claude in Academy” cost extra or affect our usage?
There’s no separate charge. A question asked in Academy counts toward that member’s normal Claude usage, the same as a chat message. If your organization has usage credits turned on, your existing monthly spend limits apply.
Does “Claude in Academy” add or use up seats?
It doesn’t add or use up seats. Members need to already have a seat in your organization to use these features.
Can admins see what members ask Claude in Academy?
Org reports, including the CSV download, show which courses members enrolled in, their status, their email address or Claude account ID, and the dates they enrolled, finished, and earned a badge. They don’t show what members asked Claude.
What happens to the questions members ask Claude in Academy?
Questions and answers aren’t saved to chat history in Academy or Claude, aren’t added to memory, and aren’t used to train models. They’re retained under your organization’s existing data retention settings.
Org reports, for organization admins
Where do I find Org reports, and who can see the report?
Sign in to Academy with the Claude account you use at work, click your avatar in the top right, and choose Org reports. If claude.ai asks you to approve access to reports, approve it. Everyone who is signed in sees the Org reports menu item, but the report opens for your Claude organization’s Primary owner, Owners, and Admins, and for members whose custom role includes the Analytics permission. Members without access see a message that Org reports aren’t available for their account. If you’re an admin but can’t see your organization’s report, Academy may be connected to a personal account or another organization: see how to switch accounts.
Who is included in Org reports?
Current members of your organization, for the courses that count toward it. Each course counts toward the organization the learner was signed in with when the course was first added to their Academy history, either by enrolling in it on Academy or by importing their Skilljar history, whichever happened first, unless the learner later moves it. A course first added in another organization doesn’t appear, even if they finish it after joining yours. A course first added on a personal Claude account doesn’t appear either until the learner moves it to your organization. A moved course keeps its original dates. When someone leaves your organization, their rows disappear from the report, including past completions and badges, and reappear if they rejoin with the same Claude account. If a learner deletes their Academy data or their Claude account, their rows are deleted permanently.
What’s in the Org reports CSV download?
One row per learner per course, with these columns: claude_account_id, learner_email, course_slug, course_title, state (Enrolled, In progress, Completed, Badge earned, or Withdrawn), enrolled_at, completed_at, and badge_issued_at. Times are in UTC. Some rows have an empty learner_email; claude_account_id still identifies them. If a learner’s badge is deleted, their row shows Completed with an empty badge_issued_at until they claim a new badge. The download includes every row that matches the Learners table’s search, course, and status filters, not just the page on screen, so if any filters are set, click “Clear all” first to download every row. The 30 days, 90 days, and All time buttons don’t change it. The report doesn’t include quiz scores, attempts, or time spent.
Content and licensing
I want to partner with you to create content
Thanks for your interest. Anthropic isn’t taking on content partnerships right now because of the number of requests.
Can I license this content / host it internally for my company?
No, we don’t offer content licensing or provide courses to host internally. You’re welcome to link to Claude Academy courses from your own site or learning platform instead.
Learning through your company or Anthropic’s partner program
I take courses through my company, or on anthropic-partners.skilljar.com. Does the anthropic.skilljar.com shutdown affect me?
If you learn on anthropic-partners.skilljar.com, the training site for companies in Anthropic’s partner program, this shutdown doesn’t affect that site. If your company set you up on anthropic.skilljar.com, import your own history before it closes in early December (see how to import above). Check with whoever runs your training program about anything else your company arranged there.