Loading

Use Claude Academy from Claude

Claude Academy is Anthropic’s free learning site for Claude. The Claude Academy connector lets Claude search Academy’s courses, tutorials, and use cases and read them for you in the conversation. It’s read-only, and you don’t need an account or sign-in.

What the connector does

The connector is a Model Context Protocol (MCP) server at https://academy.claude.com/mcp with four read-only tools. Ask for a course on a topic, browse what is available for a product, or open a tutorial and work through it with Claude. Every answer links back to academy.claude.com so you can continue on the site.

Search Claude Academy search_academy

Keyword search across courses, lessons, tutorials, and use cases, optionally limited to one kind of content or one product. Returns ranked results with links, and says which pages include video.

Get a Claude Academy item get_content

Reads one item by its Academy path or URL. Lessons, tutorials, and use cases come back in full; a course returns its summary, objectives, and ordered lesson list. A quiz or members-only lesson returns its summary, objectives, and outline — open it on the site. A page with video says how many.

List Claude Academy content list_content

Lists everything published on Academy, optionally filtered by kind or product. Courses show their lesson count; lessons are listed only when you ask for kind=lesson (or through their course). Items with video say how many.

Show a Claude Academy item show_content

Shows you one course, lesson, tutorial, or use case. In apps that support it, the item appears as an interactive card in the conversation, where you can read it with its images. Picking a lesson on a course’s card usually opens it there. Most exercises run in the card when you use Claude in a recent version of the desktop app or of Chrome on a computer. What you type in them clears when you change lessons or close the card. Where an exercise can’t run, the card links to it on the site. You watch videos, take quizzes and quick checks, and read members-only lessons outside the card. Other apps get the item’s text and link, as with get_content.

Content is English-language; Academy’s translated pages aren’t searched. You can filter by kind (course, lesson, tutorial, use case) and by product — Claude, Claude Cowork, Claude Code, the Claude Platform, and the other products Academy covers.

How to add it

Claude on the web and desktop

  1. Open Customize → Connectors and choose Discover.
  2. Find Claude Academy and click Connect. There is nothing to sign in to — it’s ready immediately.
  3. In a chat, open the tools menu and make sure Claude Academy is enabled.

On Team and Enterprise plans an organization owner or admin may need to enable the connector for the organization first. If it is not in the directory yet, add it as a custom connector named “Claude Academy” with the URL https://academy.claude.com/mcp.

Claude Cowork

Cowork uses the same connectors as Claude on the web and desktop: connect it once under Customize → Connectors and it is available in Cowork sessions.

Claude Code

claude mcp add --transport http claude-academy https://academy.claude.com/mcp

Then /mcp inside Claude Code shows it as connected.

Other MCP clients

It’s a standard Streamable HTTP server. Opening https://academy.claude.com/mcp in a browser returns a ready-to-paste JSON configuration snippet.

Try these prompts

  • “Search Claude Academy for courses about building MCP servers and give me the links.”

    search_academy
  • “List every Academy tutorial for Claude Cowork.”

    list_content
  • “Open the Academy tutorial at https://academy.claude.com/tutorials/creating-your-first-skill and walk me through it step by step.”

    show_content
  • “What does the Claude Code 101 course cover? Show me its lesson list.”

    get_content
  • “Which Academy courses are about AI fluency for educators?”

    search_academy

Troubleshooting

Claude Academy is not responding, or shows a connection error

The endpoint is https://academy.claude.com/mcp exactly (a trailing slash is fine). Opening it in a browser should show a short JSON configuration — if that works, the server is up and the problem is on the client side: check that the connector is enabled in the chat’s tools menu or, in Claude Code, run /mcp. If your network blocks academy.claude.com, ask your IT team to allow it.

Claude says it cannot find something that is on the site

Search covers English content only, and the index refreshes with each site release, so very new content can lag briefly. Try a broader keyword, or give Claude the page URL and ask it to read that page.

A lesson came back as an outline only

That lesson is a quiz, or is members-only on the site, so the connector carries its summary, objectives, and outline but no text. Follow the link to open it on academy.claude.com.

Claude gave me text or a link instead of a card

Not every app can show the card. Claude usually shows it when you ask for the item itself, for example “Show me that lesson,” and may ask for your permission first. Without the card, you still get the link, which opens the item on academy.claude.com.

“not_found” or “invalid_path” when opening a URL

Reading an item uses the path of the link you give, for example /tutorials/…, /courses/…, or /use-cases/… on academy.claude.com, or the full URL starting with https://; a typo gives not_found. Check the link, or search first and use a result’s URL.

My progress and completion badges are missing

The connector only reads public learning content. Sign in at academy.claude.com to see your progress and completion badges.

Privacy

The connector is anonymous: there’s no account, sign-in, or token, and it doesn’t know who you are or see your conversation. It receives only the search words or page path Claude sends for a tool call and returns public Academy content. Server logs record which tool was called, the filter values used, the Academy page that was read, how many results came back or an error code, and the MCP client’s reported name and version — never the search text or who you are. Where search ranks by meaning, one of Anthropic’s service providers also processes the search words. See What happens to what I type in search?

The card also calls the connector itself, with the page’s path and which images or exercise code it needs, and the logs record those calls the same way. What you type in an exercise isn’t saved, and the card doesn’t send it to the connector or to Claude. When you open a lesson from inside the card, the card tells Claude which lesson is open. Sometimes picking a lesson writes a message from you asking Claude to teach it instead. In some apps, your browser loads the card’s images and fonts directly from academy.claude.com.

Anthropic’s Privacy Policy and Usage Policy apply.

Support

Questions or problems with the connector: use the support messenger in the corner of any Academy page, or start with the Claude Academy FAQ. Found a mistake in a course or tutorial Claude read to you? Send us the page and the snippet through the messenger and we will route it to the content team.